# Individual Contributor License Agreement ("Agreement") v2.2

Thank you for your interest in the claude-code-playground project (the "Project"), owned and managed by Anthropic, PBC (the "Company"). To clarify the intellectual property license granted with Contributions from any person or entity, the Company must have on file a signed Contributor License Agreement ("CLA") from each Contributor, indicating agreement with the license terms below. This agreement is for your protection as a Contributor as well as the protection of the Company and its users. It does not change your rights to use your own Contributions for any other purpose.

You accept and agree to the following terms and conditions for Your Contributions (present and future) that you submit to the Company. In return, the Company shall not use Your Contributions in a way that is contrary to the public benefit or inconsistent with its bylaws in effect at the time of the Contribution. Except for the license granted herein to the Company and recipients of software distributed by the Company, You reserve all right, title, and interest in and to Your Contributions.

## 1. Definitions

"You" (or "Your") shall mean the copyright owner or legal entity authorized by the copyright owner that is making this Agreement with the Company. For legal entities, the entity making a Contribution and all other entities that control, are controlled by, or are under common control with that entity are considered to be a single Contributor. For the purposes of this definition, "control" means (i) the power, direct or indirect, to cause the direction or management of such entity, whether by contract or otherwise, or (ii) ownership of fifty percent (50%) or more of the outstanding shares, or (iii) beneficial ownership of such entity.

"Contribution" shall mean any original work of authorship, including any modifications or additions to an existing work, that is intentionally submitted by You to the Company for inclusion in, or documentation of, any of the products owned or managed by the Company (the "Work"). For the purposes of this definition, "submitted" means any form of electronic, verbal, or written communication sent to the Company or its representatives, including but not limited to communication on electronic mailing lists, source code control systems, and issue tracking systems that are managed by, or on behalf of, the Company for the purpose of discussing and improving the Work, but excluding communication that is conspicuously marked or otherwise designated in writing by You as "Not a Contribution."

## 2. Grant of Copyright License

Subject to the terms and conditions of this Agreement, You hereby grant to the Company and to recipients of software distributed by the Company a perpetual, worldwide, non-exclusive, no-charge, royalty-free, irrevocable copyright license to reproduce, prepare derivative works of, publicly display, publicly perform, sublicense, and distribute Your Contributions and such derivative works.

## 3. Grant of Patent License

Subject to the terms and conditions of this Agreement, You hereby grant to the Company and to recipients of software distributed by the Company a perpetual, worldwide, non-exclusive, no-charge, royalty-free, irrevocable (except as stated in this section) patent license to make, have made, use, offer to sell, sell, import, and otherwise transfer the Work, where such license applies only to those patent claims licensable by You that are necessarily infringed by Your Contribution(s) alone or by combination of Your Contribution(s) with the Work to which such Contribution(s) was submitted. If any entity institutes patent litigation against You or any other entity (including a cross-claim or counterclaim in a lawsuit) alleging that your Contribution, or the Work to which you have contributed, constitutes direct or contributory patent infringement, then any patent licenses granted to that entity under this Agreement for that Contribution or Work shall terminate as of the date such litigation is filed.

## 4. Legal Entitlement

You represent that you are legally entitled to grant the above license. If your employer(s) has rights to intellectual property that you create that includes your Contributions, you represent that you have received permission to make Contributions on behalf of that employer, that your employer has waived such rights for your Contributions to the Company, or that your employer has executed a separate Corporate CLA with the Company.

## 5. Original Creation

You represent that each of Your Contributions is Your original creation (see section 7 for submissions on behalf of others). You represent that Your Contribution submissions include complete details of any third-party license or other restriction (including, but not limited to, related patents and trademarks) of which you are personally aware and which are associated with any part of Your Contributions.

## 6. Support and Warranties

You are not expected to provide support for Your Contributions, except to the extent You desire to provide support. You may provide support for free, for a fee, or not at all. Unless required by applicable law or agreed to in writing, You provide Your Contributions on an "AS IS" BASIS, WITHOUT WARRANTIES OR CONDITIONS OF ANY KIND, either express or implied, including, without limitation, any warranties or conditions of TITLE, NON-INFRINGEMENT, MERCHANTABILITY, or FITNESS FOR A PARTICULAR PURPOSE.

## 7. Third-Party Work

Should You wish to submit work that is not Your original creation, You may submit it to the Company separately from any Contribution, identifying the complete details of its source and of any license or other restriction (including, but not limited to, related patents, trademarks, and license agreements) of which you are personally aware, and conspicuously marking the work as "Submitted on behalf of a third-party: [named here]".

## 8. Notification

You agree to notify the Company of any facts or circumstances of which you become aware that would make these representations inaccurate in any respect.
