# Contributor Covenant Code of Conduct

## Our Pledge

We as members, contributors, and leaders pledge to make participation in our community a harassment-free experience for everyone, regardless of age, body size, visible or invisible disability, ethnicity, sex characteristics, gender identity and expression, level of experience, education, socio-economic status, nationality, personal appearance, race, caste, color, religion, or sexual identity and orientation.

We pledge to act and interact in ways that contribute to an open, welcoming, diverse, inclusive, and healthy community.

## Our Standards

Examples of behavior that contributes to a positive environment for our community include:

* Demonstrating empathy and kindness toward other people
* Being respectful of differing opinions, viewpoints, and experiences
* Giving and gracefully accepting constructive feedback
* Accepting responsibility and apologizing to those affected by our mistakes, and learning from the experience
* Focusing on what is best not just for us as individuals, but for the overall community

Examples of unacceptable behavior include:

* The use of sexualized language or imagery, and sexual attention or advances of any kind
* Trolling, insulting or derogatory comments, and personal or political attacks
* Public or private harassment
* Publishing others' private information, such as a physical or email address, without their explicit permission
* Other conduct which could reasonably be considered inappropriate in a professional setting

## Enforcement Responsibilities

Community leaders are responsible for clarifying and enforcing our standards of acceptable behavior and will take appropriate and fair corrective action in response to any behavior that they deem inappropriate, threatening, offensive, or harmful.

Community leaders have the right and responsibility to remove, edit, or reject comments, commits, code, wiki edits, issues, and other contributions that are not aligned to this Code of Conduct, and will communicate reasons for moderation decisions when appropriate.

## Scope

This Code of Conduct applies within all community spaces, and also applies when an individual is officially representing the community in public spaces. Examples of representing our community include using an official e-mail address, posting via an official social media account, or acting as an appointed representative at an online or offline event.

## Enforcement

Instances of abusive, harassing, or otherwise unacceptable behavior may be reported to the community leaders responsible for enforcement, the maintainers listed in [CODEOWNERS](CODEOWNERS), or to GitHub using its [content reporting tools](https://docs.github.com/en/communities/maintaining-your-safety-on-github/reporting-abuse-or-spam). All complaints will be reviewed and investigated promptly and fairly.

All community leaders are obligated to respect the privacy and security of the reporter of any incident.

## Enforcement Guidelines

Community leaders will follow these Community Impact Guidelines in determining the consequences for any action they deem in violation of this Code of Conduct:

### 1. Correction

**Community Impact**: Use of inappropriate language or other behavior deemed unprofessional or unwelcome in the community.

**Consequence**: A private, written warning from community leaders, providing clarity around the nature of the violation and an explanation of why the behavior was inappropriate. A public apology may be requested.

### 2. Warning

**Community Impact**: A violation through a single incident or series of actions.

**Consequence**: A warning with consequences for continued behavior. No interaction with the people involved, including unsolicited interaction with those enforcing the Code of Conduct, for a specified period of time. This includes avoiding interactions in community spaces as well as external channels like social media. Violating these terms may lead to a temporary or permanent ban.

### 3. Temporary Ban

**Community Impact**: A serious violation of community standards, including sustained inappropriate behavior.

**Consequence**: A temporary ban from any sort of interaction or public communication with the community for a specified period of time. No public or private interaction with the people involved, including unsolicited interaction with those enforcing the Code of Conduct, is allowed during this period. Violating these terms may lead to a permanent ban.

### 4. Permanent Ban

**Community Impact**: Demonstrating a pattern of violation of community standards, including sustained inappropriate behavior, harassment of an individual, or aggression toward or disparagement of classes of individuals.

**Consequence**: A permanent ban from any sort of public interaction within the community.

## Attribution

This Code of Conduct is adapted from the [Contributor Covenant][homepage], version 2.1, available at [https://www.contributor-covenant.org/version/2/1/code_of_conduct.html][v2.1].

Community Impact Guidelines were inspired by [Mozilla's code of conduct enforcement ladder][Mozilla CoC].

For answers to common questions about this code of conduct, see the FAQ at [https://www.contributor-covenant.org/faq][FAQ]. Translations are available at [https://www.contributor-covenant.org/translations][translations].

[homepage]: https://www.contributor-covenant.org
[v2.1]: https://www.contributor-covenant.org/version/2/1/code_of_conduct.html
[Mozilla CoC]: https://github.com/mozilla/diversity
[FAQ]: https://www.contributor-covenant.org/faq
[translations]: https://www.contributor-covenant.org/translations
